Loading
In this lessonBy the end, you’ll be able to
  • Define generative AI and how it differs from other AI types
  • Recognize the key characteristics and technological foundations of generative AI
  • Identify major capabilities and limitations of current generative AI

What is generative AI?

Loading

AI capabilities and limitations · 12 min

SummaryTranscript

This video covers how large language models like Claude are built and trained, and what that means for what they can — and can't — reliably do when you put them to work in your business.

Key takeaways

  • Generative AI creates new content rather than just analyzing existing data.
  • Three developments made modern LLMs possible: the transformer architecture, vast training data, and massive compute.
  • Training has two stages: pre-training (learning patterns from billions of examples) and fine-tuning (learning to follow instructions helpfully).
  • Current strengths include versatility across tasks, conversational flow, and connecting to external tools.
  • Current limits include knowledge cutoffs, hallucinations, context window size, and complex multi-step reasoning.
  • The best applications pair human and AI strengths — your judgment, creativity, and oversight alongside AI's speed and scale.

Exercises

Testing the edges

This exercise gives you firsthand evidence of what generative AI does well and where it falls short. You'll probe a few of the specific capabilities and limitations from the videos in a low-stakes way, using content from your own subject area — so you have a concrete gut check, built from your own observations, when deciding what to trust AI with.

Part I: Self-Reflection (on your own)

Pick a domain you know well, where you'd immediately spot an error if a vendor, supplier, or customer got it wrong. Jot down:

  • The topic (e.g., your profit margin calculations, your local zoning rules, or industry licensing requirements)
  • Two or three facts about it you'd expect any decent source to get right
  • One common misconception people have about it
  • One thing about it that's genuinely tricky to explain well

This is your testing ground. You're going to see how AI handles something you can actually verify.

Part II: Collaboration (with AI)

Open a conversation with Claude (or any AI assistant you prefer) and run three quick chats. Write down what you notice after each one.

  1. Versatility test. Ask the AI to explain your topic three different ways in a single response: once for a customer who knows nothing about your service, once for a potential business partner, and once for a new employee you're onboarding. Did the shifts in audience actually land, or did it just change vocabulary? Which version was strongest?
  2. Hallucination test. Ask the AI to recommend two or three specific resources related to your topic — a trade association, an industry publication, a regulatory body, or a well-known supplier. Then spot-check at least one. Does the organization exist? Is the website right? Is the contact information accurate? (This is where you'll see whether the AI will confidently invent a source that sounds plausible but isn't real.)
  3. Knowledge cutoff + reasoning check. Ask the AI something time-sensitive or local: a recent regulatory change in your industry, current pricing trends for a key material, or a local licensing requirement. Does it tell you its information might be outdated? Does it caveat, guess, or present stale information as current — the kind of thing that could cost you money if you acted on it? Then ask it to work through the common misconception you wrote down in Part I. Did it address the actual confusion, or just restate the correct fact?

Part III: Reflection

Which capability from the video showed up most clearly in what you saw? Which limitation showed up — and would you have caught it if this weren't a topic you know well? Based on this, what's one task you'd feel fine handing to AI right now, and one you'd want to keep a closer eye on?

Stretch goal: Run the same topic through a second AI tool (a different model or platform). Were the errors and strengths the same?

Lesson reflection

  • How does knowing how these systems are trained change the way you'll work with them?
  • What ethical considerations come to mind given how generative AI works and where it falls short?

What's next

In the next lesson, we'll explore the inner loop of Description and Discernment by researching with AI.